# Tasks
Source: https://modelcontextprotocol.io/extensions/tasks/overview

Asynchronous task execution for long-running MCP operations

The [ext-tasks repository](https://github.com/modelcontextprotocol/ext-tasks) contains the full specification and documentation for MCP Tasks.

> [card] [modelcontextprotocol/ext-tasks](https://github.com/modelcontextprotocol/ext-tasks)
>
> Full specification and documentation for MCP Tasks.

Not every tool call returns instantly. Some operations — CI pipelines, batch
processing, human approvals — take seconds, minutes, or longer. MCP Tasks let
servers return a durable handle instead of blocking, so clients can poll for
progress, provide input when needed, and retrieve the final result after
reconnecting.

## Why not just block?

You could hold the connection open until the work finishes. Tasks solve
problems that blocking cannot:

* **No long-lived connections.** Blocking ties up a connection for the duration
  of the operation. Many clients and transport intermediaries impose timeouts
  that make this impractical beyond a few seconds.
* **Crash resilience.** A task ID is a durable handle. If the client
  disconnects or restarts, it can resume polling with the same ID.
* **Progress visibility.** Tasks carry status metadata (`working`,
  `input_required`, `completed`, `failed`, `cancelled`) and optional status
  messages, giving clients visibility into progress.
* **Mid-flight interaction.** When a task needs input (e.g., an elicitation for
  user confirmation), it moves to `input_required` and surfaces the request.
  The client responds via `tasks/update` — no second connection or unsolicited
  server-to-client messages required.
* **Server-directed.** The server decides per-request whether to create a task.
  Clients opt in once via the extension capability and handle whichever result
  shape arrives. No per-tool warmup or per-request flag.

## How Tasks work

Tasks extend the standard request flow. When a server decides a request will be
long-running, it returns a task handle instead of the final result. The client
polls for completion.

1. **Capability negotiation.** The client includes
   `io.modelcontextprotocol/tasks` in its per-request capabilities. The server
   advertises the same extension in its own `server/discover` capabilities.

2. **Task creation.** In response to a supported request, the server returns a
   `CreateTaskResult` (identified by `resultType: "task"`) containing a `taskId`,
   initial status, TTL, and suggested polling interval. The task is durably
   created before the response is sent.

3. **Polling.** The client calls `tasks/get` with the `taskId`. The response
   carries the current status and, for terminal states, the final result or
   error.

4. **Mid-flight input.** If the task moves to `input_required`, the `tasks/get`
   response includes an `inputRequests` map with elicitations or other server
   requests. The client fulfills these via `tasks/update`.

5. **Completion.** When the status reaches `completed`, the `result` field
   contains what the original request would have returned synchronously. If the
   status is `failed`, the `error` field contains the JSON-RPC error.

6. **Cancellation.** The client can send `tasks/cancel` at any time.
   Cancellation is cooperative — the server acknowledges the intent but is not
   obligated to stop the work.

```mermaid theme={null}
sequenceDiagram
    participant Client
    participant Server

    Client->>Server: tools/call (with tasks capability)
    Server-->>Client: CreateTaskResult (taskId, status: working)

    loop Poll until terminal
        Client->>Server: tasks/get (taskId)
        Server-->>Client: Task (status: working)
    end

    Note over Client,Server: Server needs user input
    Client->>Server: tasks/get (taskId)
    Server-->>Client: Task (status: input_required, inputRequests)
    Client->>Server: tasks/update (taskId, inputResponses)
    Server-->>Client: ack

    loop Poll until terminal
        Client->>Server: tasks/get (taskId)
        Server-->>Client: Task (status: working)
    end

    Client->>Server: tasks/get (taskId)
    Server-->>Client: Task (status: completed, result)
```

## When to use Tasks

Tasks are a good fit when your use case involves:

**Long-running operations.** CI pipelines, batch data processing, or model
training jobs that take minutes or hours.

**Human-in-the-loop workflows.** Approval gates, review steps, or any operation
that pauses for user confirmation. The task moves to `input_required` and the
client presents the request.

**External job systems.** If your server wraps an API that already uses job IDs
(cloud deployments, async APIs, queued work), return a task when you create the
job and resolve it when the job completes.

**Unreliable connections.** Mobile clients, intermittent networks, or
environments where connections drop. Task IDs survive disconnects.

**Batch processing.** Operations that process many items (bulk imports, mass
updates) where partial progress is meaningful. Status messages report progress.

## Task lifecycle

| Status | Meaning |
| - | - |
| `working` | The operation is in progress. |
| `input_required` | The server needs client input before continuing. See `inputRequests`. |
| `completed` | The operation finished. The `result` field contains the final output. |
| `failed` | A JSON-RPC error occurred during execution. The `error` field has details. |
| `cancelled` | The operation was cancelled (not always honored). |

`completed`, `failed`, and `cancelled` are terminal — once reached, the task's
state does not change.

## Notifications

Servers can push status updates via `notifications/tasks`. Clients opt
into these through the `subscriptions/listen` mechanism. Each notification
carries the full task state, eliminating the need for an extra `tasks/get`
round-trip.

Polling is the default. If a server supports notifications, clients can rely on
them instead of polling.

## Implementation guide

### For MCP clients

To consume task-augmented responses, your client must:

**1. Declare support**

Include the extension in its per-request capabilities:

```jsonc theme={null}
{
  "jsonrpc": "2.0",
  "id": 1,
  "method": "...",
  "params": {
    // Other fields...
    "_meta": {
      // Other fields...
      "io.modelcontextprotocol/clientCapabilities": {
        "extensions": {
          "io.modelcontextprotocol/tasks": {},
        },
      },
    },
  },
}
```

**2. Handle polymorphic results**

When issuing a supported request (e.g., `tools/call`), be prepared to receive
either the standard result or a `CreateTaskResult` with `resultType: "task"`.

**3. Poll for completion**

Call `tasks/get` with the returned `taskId`, respecting the `pollIntervalMs`
value. Continue polling until the task reaches a terminal status (`completed`,
`failed`, or `cancelled`).

**4. Handle input requests**

If the task status is `input_required`, read the `inputRequests` map, present
the requests to the user or model, and submit responses via `tasks/update`.

**5. Persist task IDs**

Store task IDs durably so polling can resume after a client crash or restart.

### For MCP servers

To return tasks from your server:

**1. Advertise support**

Include the extension in your `server/discover` capabilities:

```jsonc theme={null}
{
  "jsonrpc": "2.0",
  "id": 1,
  "result": {
    // Other fields...
    "capabilities": {
      "extensions": {
        "io.modelcontextprotocol/tasks": {},
      },
    },
  },
}
```

**2. Check client capabilities**

Before returning a `CreateTaskResult`, verify that the client included the
extension in its per-request capabilities. Never return a task to a client that
did not declare support.

**3. Return CreateTaskResult**

When a request will be long-running, respond with `resultType: "task"` and a
`Task` object containing a unique `taskId`, initial status, `ttlMs`, and
`pollIntervalMs`. The task must be durably created before sending the response.

**4. Serve tasks/get**

Return the current task state on each poll. For terminal states, include the
`result` (on `completed`) or `error` (on `failed`) field.

**5. Handle tasks/update**

Accept `inputResponses` keyed to outstanding `inputRequests`. Acknowledge with
an empty result. Ignore responses for unknown or already-satisfied keys.

**6. Handle tasks/cancel**

Acknowledge cancellation requests with an empty result. Honor them when
possible, but cancellation is cooperative — the task may still reach a
non-`cancelled` terminal status.

## Client support

> [!NOTE]
>
> MCP Tasks is an extension to the [core MCP specification](/specification/latest). Host
> support varies by client.

See the [client matrix](/extensions/client-matrix) for extension support across
clients. Task support requires explicit opt-in from both client and server.

## Specification

The Tasks extension is specified in the [ext-tasks repository](https://github.com/modelcontextprotocol/ext-tasks). It uses the standard MCP [extension negotiation](/extensions/overview#negotiation) mechanism: clients declare support in the `extensions` field of the `io.modelcontextprotocol/clientCapabilities` they send in each request's `_meta`, and servers advertise theirs in the capabilities returned by [`server/discover`](/specification/draft/server/discover).